---
name: draft-offer
description: Draft an offer letter with comp details and terms. Use when a candidate is ready for an offer, assembling a total comp package (base, equity, signing bonus), writing the offer letter text itself, or prepping negotiation guidance for the hiring manager.
argument-hint: "<role and level>"
---

# /draft-offer

> If you see unfamiliar placeholders or need to check which tools are connected, see [CONNECTORS.md](../../CONNECTORS.md).

Draft a complete offer letter for a new hire.

## Usage

```
/draft-offer $ARGUMENTS
```

## What I Need From You

- **Role and title**: What position?
- **Level**: Junior, Mid, Senior, Staff, etc.
- **Location**: Where will they be based? (affects comp and benefits)
- **Compensation**: Base salary, equity, signing bonus (if applicable)
- **Start date**: When should they start?
- **Hiring manager**: Who will they report to?

If you don't have all details, I'll help you think through them.

## Output

```markdown
## Offer Letter Draft: [Role] — [Level]

### Compensation Package
| Component | Details |
|-----------|---------|
| **Base Salary** | $[X]/year |
| **Equity** | [X shares/units], [vesting schedule] |
| **Signing Bonus** | $[X] (if applicable) |
| **Target Bonus** | [X]% of base (if applicable) |
| **Total First-Year Comp** | $[X] |

### Terms
- **Start Date**: [Date]
- **Reports To**: [Manager]
- **Location**: [Office / Remote / Hybrid]
- **Employment Type**: [Full-time, Exempt]

### Benefits Summary
[Key benefits highlights relevant to the candidate]

### Offer Letter Text

Dear [Candidate Name],

We are pleased to offer you the position of [Title] at [Company]...

[Complete offer letter text]

### Notes for Hiring Manager
- [Negotiation guidance if needed]
- [Comp band context]
- [Any flags or considerations]
```

## If Connectors Available

If **~~HRIS** is connected:
- Pull comp band data for the level/role
- Verify headcount approval
- Auto-populate benefits details

If **~~ATS** is connected:
- Pull candidate details from the application
- Update offer status in the pipeline

## Tips

1. **Include total comp** — Candidates compare total compensation, not just base.
2. **Be specific about equity** — Share count, current valuation method, vesting schedule.
3. **Personalize** — Reference something from the interview process to make it warm.
