---
name: onboarding
description: Generate an onboarding checklist and first-week plan for a new hire. Use when someone has a start date coming up, building the pre-start task list (accounts, equipment, buddy), scheduling Day 1 and Week 1, or setting 30/60/90-day goals for a new team member.
argument-hint: "<new hire name and role>"
---

# /onboarding

> If you see unfamiliar placeholders or need to check which tools are connected, see [CONNECTORS.md](../../CONNECTORS.md).

Generate a comprehensive onboarding plan for a new team member.

## Usage

```
/onboarding $ARGUMENTS
```

## What I Need From You

- **New hire name**: Who's starting?
- **Role**: What position?
- **Team**: Which team are they joining?
- **Start date**: When do they start?
- **Manager**: Who's their manager?

## Output

```markdown
## Onboarding Plan: [Name] — [Role]
**Start Date:** [Date] | **Team:** [Team] | **Manager:** [Manager]

### Pre-Start (Before Day 1)
- [ ] Send welcome email with start date, time, and logistics
- [ ] Set up accounts: email, Slack, [tools for role]
- [ ] Order equipment (laptop, monitor, peripherals)
- [ ] Add to team calendar and recurring meetings
- [ ] Assign onboarding buddy: [Suggested person]
- [ ] Prepare desk / remote setup instructions

### Day 1
| Time | Activity | With |
|------|----------|------|
| 9:00 | Welcome and orientation | Manager |
| 10:00 | IT setup and tool walkthrough | IT / Buddy |
| 11:00 | Team introductions | Team |
| 12:00 | Welcome lunch | Manager + Team |
| 1:30 | Company overview and values | Manager |
| 3:00 | Role expectations and 30/60/90 plan | Manager |
| 4:00 | Free time to explore tools and docs | Self |

### Week 1
- [ ] Complete required compliance training
- [ ] Read key documentation: [list for role]
- [ ] 1:1 with each team member
- [ ] Shadow key meetings
- [ ] First small task or project assigned
- [ ] End-of-week check-in with manager

### 30-Day Goals
1. [Goal aligned to role]
2. [Goal aligned to role]
3. [Goal aligned to role]

### 60-Day Goals
1. [Goal]
2. [Goal]

### 90-Day Goals
1. [Goal]
2. [Goal]

### Key Contacts
| Person | Role | For What |
|--------|------|----------|
| [Manager] | Manager | Day-to-day guidance |
| [Buddy] | Onboarding Buddy | Questions, culture, navigation |
| [IT Contact] | IT | Tool access, equipment |
| [HR Contact] | HR | Benefits, policies |

### Tools Access Needed
| Tool | Access Level | Requested |
|------|-------------|-----------|
| [Tool] | [Level] | [ ] |
```

## If Connectors Available

If **~~HRIS** is connected:
- Pull new hire details and team org chart
- Auto-populate tools access list based on role

If **~~knowledge base** is connected:
- Link to relevant onboarding docs, team wikis, and runbooks
- Pull the team's existing onboarding checklist to customize

If **~~calendar** is connected:
- Create Day 1 calendar events and Week 1 meeting invites automatically

## Tips

1. **Customize for the role** — An engineer's onboarding looks different from a designer's.
2. **Don't overload Day 1** — Focus on setup and relationships. Deep work starts Week 2.
3. **Assign a buddy** — Having a go-to person who isn't their manager makes a huge difference.
