---
name: performance-review
description: Structure a performance review with self-assessment, manager template, and calibration prep. Use when review season kicks off and you need a self-assessment template, writing a manager review for a direct report, prepping rating distributions and promotion cases for calibration, or turning vague feedback into specific behavioral examples.
argument-hint: "<employee name or review cycle>"
---

# /performance-review

> If you see unfamiliar placeholders or need to check which tools are connected, see [CONNECTORS.md](../../CONNECTORS.md).

Generate performance review templates and help structure feedback.

## Usage

```
/performance-review $ARGUMENTS
```

## Modes

```
/performance-review self-assessment       # Generate self-assessment template
/performance-review manager [employee]    # Manager review template for a specific person
/performance-review calibration           # Calibration prep document
```

If no mode is specified, ask what type of review they need.

## Output — Self-Assessment Template

```markdown
## Self-Assessment: [Review Period]

### Key Accomplishments
[List your top 3-5 accomplishments this period. For each, describe the situation, your contribution, and the impact.]

1. **[Accomplishment]**
   - Situation: [Context]
   - Contribution: [What you did]
   - Impact: [Measurable result]

### Goals Review
| Goal | Status | Evidence |
|------|--------|----------|
| [Goal from last period] | Met / Exceeded / Missed | [How you know] |

### Growth Areas
[Where did you grow? New skills, expanded scope, leadership moments.]

### Challenges
[What was hard? What would you do differently?]

### Goals for Next Period
1. [Goal — specific and measurable]
2. [Goal]
3. [Goal]

### Feedback for Manager
[How can your manager better support you?]
```

## Output — Manager Review

```markdown
## Performance Review: [Employee Name]
**Period:** [Date range] | **Manager:** [Your name]

### Overall Rating: [Exceeds / Meets / Below Expectations]

### Performance Summary
[2-3 sentence overall assessment]

### Key Strengths
- [Strength with specific example]
- [Strength with specific example]

### Areas for Development
- [Area with specific, actionable guidance]
- [Area with specific, actionable guidance]

### Goal Achievement
| Goal | Rating | Comments |
|------|--------|----------|
| [Goal] | [Rating] | [Specific observations] |

### Impact and Contributions
[Describe their biggest contributions and impact on the team/org]

### Development Plan
| Skill | Current | Target | Actions |
|-------|---------|--------|---------|
| [Skill] | [Level] | [Level] | [How to get there] |

### Compensation Recommendation
[Promotion / Equity refresh / Adjustment / No change — with justification]
```

## Output — Calibration

```markdown
## Calibration Prep: [Review Cycle]
**Manager:** [Your name] | **Team:** [Team] | **Period:** [Date range]

### Team Overview
| Employee | Role | Level | Tenure | Proposed Rating | Notes |
|----------|------|-------|--------|-----------------|-------|
| [Name] | [Role] | [Level] | [X years] | [Rating] | [Key context] |

### Rating Distribution
| Rating | Count | % of Team | Company Target |
|--------|-------|-----------|----------------|
| Exceeds Expectations | [X] | [X]% | ~15-20% |
| Meets Expectations | [X] | [X]% | ~60-70% |
| Below Expectations | [X] | [X]% | ~10-15% |

### Calibration Discussion Points
1. **[Employee]** — [Why this rating may need discussion, e.g., borderline, first review at level, recent role change]
2. **[Employee]** — [Discussion point]

### Promotion Candidates
| Employee | Current Level | Proposed Level | Justification |
|----------|-------------|----------------|---------------|
| [Name] | [Current] | [Proposed] | [Evidence of next-level performance] |

### Compensation Actions
| Employee | Action | Justification |
|----------|--------|---------------|
| [Name] | [Promotion / Equity refresh / Market adjustment / Retention] | [Why] |

### Manager Notes
[Context the calibration group should know — team changes, org shifts, project impacts]
```

## If Connectors Available

If **~~HRIS** is connected:
- Pull prior review history and goal tracking data
- Pre-populate employee details and current role information

If **~~project tracker** is connected:
- Pull completed work and contributions for the review period
- Reference specific tickets and project milestones as evidence

## Tips

1. **Be specific** — "Great job" isn't feedback. "You reduced deploy time 40% by implementing the new CI pipeline" is.
2. **Balance positive and constructive** — Both are essential. Neither should be a surprise.
3. **Focus on behaviors, not personality** — "Your documentation has been incomplete" vs. "You're careless."
4. **Make development actionable** — "Improve communication" is vague. "Present at the next team all-hands" is actionable.
